# hipaa-default

For an organization under HIPAA. A mod's own call and a settings hook's call
are their author's code, and Claude Code does not hold them to the rules it
holds the model to. This mod holds them to what an administrator blocked or
denied, unless the code is the organization's own.

| Rule | Event | What it holds |
| --- | --- | --- |
| [`blocked-tool`](hooks/rules/blocked-tool.ts) | `tool.check`, where `ceiling` is `deny` | Refuses the call of a person's mod or a built-in one, by any road, and of a settings `mcp_tool` hook not known as the organization's, which is skipped while the call it guards goes on. The refusal names the tool. |
| [`unread-ceiling`](hooks/rules/unread-ceiling.ts) | `tool.check`, where `isCeilingUnread` is set | Refuses the same callers where the call could not be matched against the deny rules in managed settings. |
| [`direct-call`](hooks/rules/direct-call.ts) | `tool.check`, where `op` is set | Refuses the file or process call of a person's mod by those two rules. |

`ceiling` is `deny` on an MCP tool that is blocked for the organization or the
member's role, that a host marks `always_deny`, or that a deny rule in managed
settings names. A rule or a switch of the person's or a repository's is not a
block. Where Claude Desktop starts Claude Code through an SSH host's own
launcher, a deny sent as `--settings` or `--disallowedTools` is a block too, so
there a tool the person switched off counts as blocked. The same holds at any
start whose `--managed-settings` cannot be read.

The organization's own code passes, as `next.origin.isOrganizations` tells it:

- A settings hook known as the organization's. One whose owner could not be
  told is refused like a person's or a repository's.
- The `$.mcp.call`, `$.tool.call`, `$.agent.spawn` or `$.ui.ask` of a mod that
  managed settings seated in `prepend` or `append`, or whose delivered copy proves, as it made the call. A seat from a person's own
  settings does not count, nor does a `requiredByOrganization` mark alone. A call a
  hook rewrote is refused, and so is one a script or a `Monitor` watch makes
  for the mod.

A connector the organization blocked still refuses these calls at its gateway.

`ceiling` is also `deny` on such a call of any tool where a deny rule in managed
settings covers it, content included (`Bash(rm *)`, `Read(path)`), matched as
for the model. At the starts named above, a deny sent as `--settings` or
`--disallowedTools` counts as managed. At any other start by Claude Desktop, one sent as
`--disallowedTools` holds a mod's own call where it holds the model's, and leaves a hook's call
and a watch's poll alone, but for the Terminal, below. Not held: a shell form that
Claude Code only asks the model's user about, and any other rule that a tool applies
only while it runs. A `Grep` or `Glob` over a folder that any of these `Read` rules
reaches under is refused whole, as unread. A mod's `file_upload` to Claude in Chrome,
alone or in a `browser_batch`, or to the Desktop Browser pane is refused where one
covers a path, and as unread where one exists and a path cannot be judged.

A call of `run_in_terminal` on Claude Desktop's own `terminal` server, a mod's,
a hook's or a watch's, is read as the `Bash` line it types, from the folder in
`cwd`, against the denies that a mod's own `Bash` call meets at that start. No
allow counts, the sandbox's included. It is refused where one covers the line,
with the limits a rule has in `Bash`. Where one names `Bash`, `PowerShell`,
`Read` or `Edit`, it is refused as unread on Windows, where the line cannot be
parsed and where a word is known only as it runs. Where one names `Read` or
`Edit`, also where the folder is not known, as with `tab_id`, where the line
holds a `~` or a `$`, and where a path cannot be judged. Under such a rule with
no root, only the session's own folder is known. At a start where
`--disallowedTools` does not count as managed, an entry of it that names a path
is matched and makes nothing unread. `open_terminal_tab` is refused under a deny
on the whole of `Bash`.

A mod's `$.fs.read`, `$.fs.list`, `$.fs.stat`, `$.fs.exists`, `$.fs.write`, `$.process.run` and
`$.process.spawn` meet the same two rules as the tool call that does the same
(`Read`, `Write`, or a `Bash` line), with `op` naming the call. There a built-in
mod passes as the organization's does, each unless a hook rewrote its call. So does
the bundled `sec-default`'s `$.fs.stat` of a `.claude` folder, or of a settings file or
`keybindings.json` in one, as `next.origin.provenance` tells it. A
content rule holds a command's plain form only, and neither it nor a file rule
holds what a program does once it runs. A `PowerShell` rule is not matched: it
makes a process unreadable where the program is PowerShell or there is no Bash.
In Cowork on the person's computer, and while no session is bound,
`--disallowedTools` counts for these calls only at the starts where it counts as
managed. At the Code tab's other starts, an entry of it that names a path or a
command does not count for them.

`$.fs.remove`, `$.fs.rename` and `$.fs.copy` meet them as `$.fs.write` of each path
they change and `$.fs.read` of the one they read, then as `$.process.run` of `rm` and
`rmdir`, of `mv` or of `cp` with their paths, where a `Bash` or `PowerShell` rule is
set. A `$.fs.write` of bytes that are no UTF-8 meets those rules as a line of `tee`
with its path too.

Core's Git answer to a mod's `$.vcs.diff` meets them as `$.process.run` of
`git diff`, as `$.fs.list` of each folder down to a file it would name, and as
`$.fs.read` of one it would patch. A web page opened for a mod meets them as
`$.process.run` of the opener about to start, with the page's URL.

Everything else passes untouched. A tool set to ask runs for a mod or a hook
with nobody asked. The mod shows no card and calls nothing on `$`. Where a
hook fails, its `.catch` refuses and passes the same callers.

## Where it sits

First in the `prepend` tier, ahead of `sec-default` and whatever
`prependPlugins` lists, so no other hook answers over it or goes on past it.
It is there once the session knows its organization is under HIPAA, from the
start or from the moment it learns so. Until the organization's answer comes,
this machine's record of the same login under HIPAA counts as knowing. Seated
by that record, it stays until that login's own answer comes without the mark.

## What turns it off

`"cc-plugin-hipaa-default@builtin": false` under `enabledPlugins` in managed settings.
No other settings file does, and neither does `/plugin disable`.

## Adding a rule

One file under `hooks/rules/`, one hook with its `.catch` in
`hooks/register.ts`, one row above.
